Loading

AI as a learning partner

Lesson 345 min
In this lessonBy the end, you’ll be able to
  • Distinguish between using AI to do work versus using AI to learn
  • Apply the 4Ds specifically to learning contexts
  • Create an AI learning partner that enhances rather than replaces learning
  • Build a living learning journal that tracks your growth over time

AI as a learning partner

Loading

AI as a learning partner

SummaryTranscript

This video explores the crucial difference between using AI to do work for you versus using AI to actually learn. It walks through each of the 4Ds in a learning context: Delegation means maintaining problem awareness about what you're trying to learn and choosing AI systems designed for education; Description involves steering AI to act as a tutor or coach rather than an answer-giver; Discernment requires honestly evaluating whether you're truly learning or just along for the ride; and Diligence means following academic policies while maintaining the ability to explain and stand behind all your work. The video emphasizes that genuine learning with AI takes more effort than shortcuts but builds real understanding and skills that will serve you in exams, interviews, and your career.

Key takeaways

  • We should seek to use AI in ways that strengthen our knowledge and critical thinking skills, not weaken them.
  • Effective learning with AI means staying in the driver's seat while AI challenges and supports you
  • AI should act as a coach or tutor, not a substitute player
  • You must be able to explain and apply everything you submit, even if AI helped
  • The harder path of genuine learning with AI leads to real capability and confidence

Exercises

This exercise helps you create two powerful learning tools: an AI study buddy configured for your needs, and a living learning journal that tracks your growth.

Configuring your AI learning partner

Estimated time: 15-30 minutes.

Start a new conversation with Claude (or your preferred AI assistant), or continue from Lesson 1:

Setting up your learning partner:

  • If starting fresh, share your learning context document from Lesson 1
  • Share the video transcripts from lesson 1 and lesson 2 to help the AI understand AI Fluency and the approach you are taking
  • Explain that you want to configure the AI as a study buddy for ongoing use
  • Specify that you want help learning, not completing assignments

Establishing the learning partner's role: Work with the AI to define how it should help you learn:

  • Ask it to always start by understanding what you're trying to learn before helping
  • Request that it asks you questions rather than giving direct answers
  • Have it check your understanding before moving to new concepts
  • Ask it to provide practice problems that build on what you're studying
  • Request that it points out connections to things you've learned before

Creating your study protocols: Develop specific approaches for different learning needs, for example:

  • For problem-solving: “Guide me with hints and questions, don't solve it for me”
  • For concept review: “Test my understanding with progressively harder questions”
  • For exam prep: “Quiz me and explain why wrong answers are wrong (and why correct answers are correct)”
  • For writing: “Help me develop my own arguments through questioning”
  • For reading comprehension: “Ask me to explain key concepts in my own words”
  • For general planning: “Gather information from me about my various commitments so I can effectively plan out coursework and other activities I need to complete/attend”
  • For specific assignment planning: “Help me test my understanding of this assignment brief so I am sure I understand what is expected of me”

Testing your learning partner:

  • Try a real example from your current coursework
  • See if the AI maintains its tutoring role or slips into just giving answers
  • Adjust the instructions if needed
  • Save the configuration instructions as a conversation guide for future use

Lesson reflection

After setting up both tools, ask yourself:

  • How were these exercises different from other AI interactions you have had in the past?

What's next

Now that you have your AI learning partner and journal set up, the next lesson will show you how to apply these same principles to career development. You'll learn to use AI strategically for job searching, interview prep, and professional growth while maintaining your authentic voice.