Loading
In this lessonBy the end, you’ll be able to
  • Use AI thoughtfully for career exploration, skill building, job searching and job application support
  • Create authentic application materials with AI support while maintaining your unique voice
  • Practice interview skills with AI as your coach
  • Build a strategic approach to career development that leverages AI appropriately

AI in career planning

Loading

AI in career planning

SummaryTranscript

This video explores how to use AI as a thinking partner for career planning rather than a machine that makes decisions or creates generic content for you. It covers three main areas: career mapping (where AI provides information while you provide self-knowledge and values), skill building (where AI acts as a coach for developing specific capabilities), and job searching (where AI helps with research and practice while you maintain authenticity). The video emphasizes that employers can immediately recognize generic AI-generated application materials, and that AI Fluency itself is becoming a valuable career skill worth highlighting. Throughout, the focus is on using AI to enhance your career planning while ensuring all representations of yourself remain authentic.

Key takeaways

  • Career planning combines AI's information gathering with your self-knowledge and values
  • Generic AI-generated resumes and cover letters are easily spotted and ineffective
  • AI excels at research, brainstorming, and practice but you must drive the strategy
  • Skill building with AI requires specific goals and active practice, not passive consumption
  • AI Fluency is itself a valuable career skill to develop and showcase

Exercises

This comprehensive exercise takes you through a complete career development process using AI strategically at each stage. The timing is just a guideline - don't feel like you need to rush anything!

Career exploration & self-discovery

Estimated time: 15 minutes.

Start a conversation with Claude (or an AI of your choice) about career exploration:

Setting up the conversation:

  • Share your academic background (or reuse your document from lesson 1) and any work experience
  • Explain you're exploring career options and want AI to help you research and reflect
  • Emphasize you want to discover what's right for you, not have AI decide

Information gathering with AI:

Ask the AI to help you research:

  • What careers use skills similar to your major but in different ways
  • Emerging roles in your field of interest over the next 5-10 years
  • Real salary progressions and job market demand in your target locations
  • Day-to-day realities of roles you're considering
  • Multiple paths people have taken to reach positions you find interesting

Self-reflection with AI guidance:

Have the AI ask you questions to explore:

  • What energizes you versus drains you in your current activities
  • What trade-offs you're willing to make (salary vs. flexibility, stability vs. growth)
  • Your values and how different careers might align with them
  • Your definition of success beyond just job titles
  • What skills you genuinely enjoy using versus just happen to have

Creating your career map:

  • Ask the AI to summarize potential paths based on your discussion
  • Identify 2-3 roles that genuinely interest you
  • Note skill gaps between where you are and where you want to be
  • Save this exploration for reference

What's next

In our final lesson, we'll explore what it means to be "the human in the loop." You'll create a personal AI collaboration policy that reflects your values, develop guidelines for responsible AI use, and build a framework for continued growth in AI fluency that will serve you throughout your academic and professional journey.